# Individual Contributor License Agreement ("Agreement") v2.2

Thank you for your interest in the k12-teacher-skills project (the "Project"), owned and managed by Anthropic, PBC (the "Company"). To clarify the intellectual property license granted with Contributions from any person or entity, the Company must have on file a signed Contributor License Agreement ("CLA") from each Contributor, indicating agreement with the license terms below. This agreement is for your protection as a Contributor as well as the protection of the Company and its users. It does not change your rights to use your own Contributions for any other purpose.

You accept and agree to the following terms and conditions for Your Contributions (present and future) that you submit to the Company. In return, the Company shall not use Your Contributions in a way that is contrary to the public benefit or inconsistent with its bylaws in effect at the time of the Contribution. Except for the license granted herein to the Company and recipients of software distributed by the Company, You reserve all right, title, and interest in and to Your Contributions.

## 1. Definitions

"You" (or "Your") shall mean the copyright owner or legal entity authorized by the copyright owner that is making this Agreement with the Company. For legal entities, the entity making a Contribution and all other entities that control, are controlled by, or are under common control with that entity are considered to be a single Contributor. For the purposes of this definition, "control" means (i) the power, direct or indirect, to cause the direction or management of such entity, whether by contract or otherwise, or (ii) ownership of fifty percent (50%) or more of the outstanding shares, or (iii) beneficial ownership of such entity.

"Contribution" shall mean any original work of authorship, including any modifications or additions to an existing work, that is intentionally submitted by You to the Company for inclusion in, or documentation of, any of the products owned or managed by the Company (the "Work"). For the purposes of this definition, "submitted" means any form of electronic, verbal, or written communication sent to the Company or its representatives, including but not limited to communication on electronic mailing lists, source code control systems, and issue tracking systems that are managed by, or on behalf of, the Company for the purpose of discussing and improving the Work, but excluding communication that is conspicuously marked or otherwise designated in writing by You as "Not a Contribution."

## 2. Grant of Copyright License

Subject to the terms and conditions of this Agreement, You hereby grant to the Company and to recipients of software distributed by the Company a perpetual, worldwide, non-exclusive, no-charge, royalty-free, irrevocable copyright license to reproduce, prepare derivative works of, publicly display, publicly perform, sublicense, and distribute Your Contributions and such derivative works.

## 3. Grant of Patent License

Subject to the terms and conditions of this Agreement, You hereby grant to the Company and to recipients of software distributed by the Company a perpetual, worldwide, non-exclusive, no-charge, royalty-free, irrevocable (except as stated in this section) patent license to make, have made, use, offer to sell, sell, import, and otherwise transfer the Work, where such license applies only to those patent claims licensable by You that are necessarily infringed by Your Contribution(s) alone or by combination of Your Contribution(s) with the Work to which such Contribution(s) was submitted. If any entity institutes patent litigation against You or any other entity (including a cross-claim or counterclaim in a lawsuit) alleging that your Contribution, or the Work to which you have contributed, constitutes direct or contributory patent infringement, then any patent licenses granted to that entity under this Agreement for that Contribution or Work shall terminate as of the date such litigation is filed.

## 4. Legal Entitlement

You represent that you are legally entitled to grant the above license. If your employer(s) has rights to intellectual property that you create that includes your Contributions, you represent that you have received permission to make Contributions on behalf of that employer, that your employer has waived such rights for your Contributions to the Company, or that your employer has executed a separate Corporate CLA with the Company.

## 5. Original Creation

You represent that each of Your Contributions is Your original creation (see section 7 for submissions on behalf of others). You represent that Your Contribution submissions include complete details of any third-party license or other restriction (including, but not limited to, related patents and trademarks) of which you are personally aware and which are associated with any part of Your Contributions.

## 6. Support and Warranties

You are not expected to provide support for Your Contributions, except to the extent You desire to provide support. You may provide support for free, for a fee, or not at all. Unless required by applicable law or agreed to in writing, You provide Your Contributions on an "AS IS" BASIS, WITHOUT WARRANTIES OR CONDITIONS OF ANY KIND, either express or implied, including, without limitation, any warranties or conditions of TITLE, NON-INFRINGEMENT, MERCHANTABILITY, or FITNESS FOR A PARTICULAR PURPOSE.

## 7. Third-Party Work

Should You wish to submit work that is not Your original creation, You may submit it to the Company separately from any Contribution, identifying the complete details of its source and of any license or other restriction (including, but not limited to, related patents, trademarks, and license agreements) of which you are personally aware, and conspicuously marking the work as "Submitted on behalf of a third-party: [named here]".

## 8. Notification

You agree to notify the Company of any facts or circumstances of which you become aware that would make these representations inaccurate in any respect.
