# Code of Conduct

## Our commitment

We are committed to providing a welcoming and respectful environment for everyone who participates in this project, regardless of age, body size, disability, ethnicity, gender identity and expression, level of experience, nationality, personal appearance, race, religion, or sexual identity and orientation.

## Expected behavior

* Use welcoming and inclusive language.
* Respect differing viewpoints and experiences.
* Accept constructive criticism gracefully.
* Focus on what is best for the community and the project.
* Show empathy toward other community members.

## Unacceptable behavior

* Harassment, intimidation, or discrimination in any form.
* Trolling, insulting or derogatory comments, and personal or political attacks.
* Public or private harassment.
* Publishing others' private information without explicit permission.
* Other conduct that could reasonably be considered inappropriate in a professional setting.

## Scope

This Code of Conduct applies to all project spaces, including issues, pull requests, discussions, and any other communication channels associated with this project. It also applies when an individual is representing the project in public spaces.

## Reporting

If you experience or witness unacceptable behavior, contact support@anthropic.com.

## Enforcement

Participants who violate this Code of Conduct may be warned, temporarily banned, or permanently removed from project participation, as determined by the project maintainers. Maintainers who do not follow or enforce this Code of Conduct may face the same consequences.

## Attribution

This Code of Conduct is adapted from the Contributor Covenant, version 2.1.