# Contributing to k12-teacher-skills

Thank you for your interest in contributing. This document explains the process and what to expect.

## Contributor License Agreement

Before we can accept your contribution, you must sign our Contributor License Agreement. The CLA bot will prompt you on your first pull request; sign by replying to the bot's comment. This is a one-time requirement per contributor.

If you are contributing on behalf of your employer and your employer may have rights in your contribution, your employer should sign our Corporate CLA. Contact opensource-cla@anthropic.com to arrange this.

## Getting started

### Prerequisites

None.

### Development setup

```
git clone https://github.com/anthropics/k12-teacher-skills
```

### Running tests

To test the skill or your changes, load them into Claude.

## How to contribute

### Reporting issues

Open an issue on GitHub. When reporting a bug, include steps to reproduce, expected behavior, actual behavior, environment details, and relevant logs or error messages.

### Submitting pull requests


1. Fork the repository and create a branch from `main`.
2. Make your changes, following the code style guidelines below.
3. Add or update tests as appropriate.
4. Update documentation if your change affects public APIs or user-facing behavior.
5. Run the test suite and confirm all tests pass.
6. Open a pull request with a clear description of the change and its motivation.


## Review process

All pull requests require review from at least one maintainer before merging. We aim to provide initial feedback within a week or two.

## Questions

Open a discussion on GitHub.