# Security Policy

Thank you for helping us keep this project and the systems it interacts with secure.

## Reporting Security Issues

This repository is maintained by [Anthropic](https://www.anthropic.com/).

The security of our systems and user data is Anthropic’s top priority. We appreciate 
the work of security researchers acting in good faith in identifying and reporting potential 
vulnerabilities.

Our security program is managed on HackerOne and we ask that any validated vulnerability in 
this functionality be reported through their 
[submission form](https://hackerone.com/4f1f16ba-10d3-4d09-9ecc-c721aad90f24/embedded_submissions/new).

## Anthropic Bug Bounty

Our Bug Bounty Program Guidelines are defined on our [HackerOne program page](https://hackerone.com/anthropic).